# Overview
Source: https://modelcontextprotocol.io/specification/2026-07-28/basic/transports/index

This page defines what a transport must provide to carry MCP messages, the
standard transport bindings, and the requirements for defining new ones.

Protocol semantics are identical on every transport. A transport is a
**binding**: it defines how messages are framed and delivered, how request
metadata is carried, and how cancellation and termination are signaled. It
does not define what the messages mean: the
[message patterns](/specification/2026-07-28/basic/patterns) are part of the core
protocol and are the same on every binding. The binding pages specify the
standard transports:

1. [stdio](/specification/2026-07-28/basic/transports/stdio): newline-delimited
   messages over the standard streams of a client-launched subprocess.
2. [Streamable HTTP](/specification/2026-07-28/basic/transports/streamable-http):
   each message is an HTTP POST to a single MCP endpoint; replies arrive as
   a JSON object or a request-scoped SSE stream.

It is also possible for clients and servers to implement
[custom transports](#custom-transports).

## Messages

MCP uses JSON-RPC to encode messages. JSON-RPC messages **MUST** be UTF-8
encoded.

A binding **MUST** deliver client-sent *requests* and *notifications* to the
server, and server-sent *responses* and *notifications* to the client. No
other message direction exists: per the
[message patterns](/specification/2026-07-28/basic/patterns), servers do not
initiate JSON-RPC requests and clients do not send JSON-RPC responses.

## Request Metadata

All protocol metadata travels in the message body: every request carries its
protocol version and client capabilities in
[`_meta.io.modelcontextprotocol/*`](/specification/2026-07-28/basic/index#_meta)
fields.

A binding **MAY** additionally mirror selected body fields into envelope
metadata. The Streamable HTTP transport mirrors them into
[HTTP headers](/specification/2026-07-28/basic/transports/streamable-http#request-metadata)
so that intermediaries can route and inspect requests without parsing the
body. The body remains the source of truth; bindings that mirror metadata
define how mismatches are rejected.

## Cancellation

Each binding defines how a client abandons an in-flight request: on stdio
the client sends a `notifications/cancelled` notification; on Streamable
HTTP it closes the request's response stream. The protocol-level rules are
the same everywhere; see
[Cancellation](/specification/2026-07-28/basic/patterns/cancellation).

## Custom Transports

Clients and servers **MAY** implement additional custom transport mechanisms
to suit their specific needs. The protocol is transport-agnostic and can be
implemented over any communication channel that supports bidirectional
message exchange.

Implementers who choose to support custom transports **MUST** preserve the
JSON-RPC message format, the
[message patterns](/specification/2026-07-28/basic/patterns), and the per-request
metadata model. Custom transports **SHOULD** document their connection
establishment, message framing, and cancellation patterns to aid
interoperability.

Custom transports that run over a reliable bidirectional byte stream (e.g.,
Unix domain sockets or TCP) **SHOULD** reuse the
[stdio framing](/specification/2026-07-28/basic/transports/stdio) rather than
defining a new one: the stdio binding is just newline-delimited JSON-RPC
over a byte stream, and only its process-lifecycle rules are specific to
standard streams.

## Backward Compatibility

Earlier protocol revisions established a connection-scoped session with an
`initialize` handshake and allowed servers to initiate JSON-RPC requests.
Clients and servers that interoperate with those revisions detect the
counterpart's era and fall back as described in
[Versioning: Backward Compatibility](/specification/2026-07-28/basic/versioning#backward-compatibility-with-initialization-based-versions),
which includes a compatibility matrix for implementors. Each binding page
describes its transport-specific detection mechanics.