# stdio
Source: https://modelcontextprotocol.io/specification/2026-07-28/basic/transports/stdio

In the **stdio** transport, the client launches the MCP server as a subprocess.
The two ends communicate over the subprocess's standard streams:

* The server reads JSON-RPC messages from `stdin` and writes JSON-RPC messages to
  `stdout`.
* Each message is a single JSON-RPC request, notification, or response.
* Messages are delimited by newlines, and **MUST NOT** contain embedded newlines.
* The server **MAY** write UTF-8 strings to `stderr` for any logging purposes
  including informational, debug, and error messages.
* The client **MAY** capture, forward, or ignore the server's `stderr` output and
  **SHOULD NOT** assume `stderr` output indicates error conditions.
* The server **MUST NOT** write anything to its `stdout` that is not a valid MCP
  message.
* The client **MUST NOT** write anything to the server's `stdin` that is not a
  valid MCP message.

Standard streams are the canonical channel, but nothing in this binding
depends on them except the process lifecycle. The wire format (one
newline-delimited JSON-RPC message per line over a reliable bidirectional
byte stream) works unchanged over Unix domain sockets, TCP connections, or
any similar channel.
[Custom transports](/specification/2026-07-28/basic/transports#custom-transports)
built on such streams **SHOULD** reuse this framing and the message rules on
this page; only the subprocess-specific aspects (launch, `stderr`, shutdown
by closing the stream, process restart) need channel-specific equivalents.

## Sending Messages

The client sends messages by writing JSON-RPC *requests* and *notifications*
to the server's `stdin`, one message per line. The client **MUST NOT** write
JSON-RPC *responses*.

## Receiving Messages

The client reads server messages from `stdout`, one message per line. All
messages share this single channel; there are no per-request streams.

The server writes three kinds of messages:

1. *Responses* to client requests, correlated by JSON-RPC `id`.
2. *Notifications* that relate to an in-flight request, such as
   `notifications/progress` and `notifications/message`.
3. *Notifications* delivered for an active
   [`subscriptions/listen`][subscriptions-listen] request. Clients **MUST**
   correlate these using the `io.modelcontextprotocol/subscriptionId` field
   in `_meta`; see
   [`SubscriptionsListenRequest`][subscriptions-listen-request].

The server **MUST NOT** write JSON-RPC *requests* to `stdout`.
Server-to-client interactions are carried in
[`InputRequiredResult`][mrtr-input-required] replies; see
[Multi Round-Trip Requests][mrtr].

[mrtr]: /specification/2026-07-28/basic/patterns/mrtr

[mrtr-input-required]: /specification/2026-07-28/basic/patterns/mrtr#inputrequiredresult

[subscriptions-listen]: /specification/2026-07-28/basic/patterns/subscriptions

[subscriptions-listen-request]: /specification/2026-07-28/schema#subscriptionslistenrequest

## Request Metadata

All request metadata for the stdio transport is carried inline in the
JSON-RPC message body. The protocol version, per-request capabilities, and
optional client identity live in
[`_meta.io.modelcontextprotocol/*`][meta-fields];
the method name and arguments live where JSON-RPC puts them. There is no
header layer.

[meta-fields]: /specification/2026-07-28/basic/index#_meta

## Cancellation

To cancel an in-flight request, the client **MUST** send a
`notifications/cancelled` notification referencing the request's ID. Because
stdio is a single shared bidirectional channel, there is no per-request stream
to close. Servers **SHOULD** stop work on a cancelled request as soon as
practical and **MUST NOT** send any further messages for it. See
[Cancellation][cancellation] for the full rules.

[cancellation]: /specification/2026-07-28/basic/patterns/cancellation

## Shutdown

The client **SHOULD** initiate shutdown by:

1. Closing the input stream to the child process (the server).
2. Waiting for the server to exit.
3. If the server does not exit within a reasonable time, forcibly terminating
   the process using the mechanism appropriate for the operating system.

On POSIX systems, forced termination typically escalates from
[`SIGTERM`][sigterm]
to `SIGKILL`. On Windows, where POSIX signals are not available, clients can
use [`TerminateProcess`][terminateprocess]
or [Job Objects][job-objects].

Servers **SHOULD** exit promptly when their standard input is closed or reads
return end-of-file. This is the primary graceful-shutdown signal and the only
portable one, so honoring it reduces the need for forced termination.

The server **MAY** initiate shutdown by closing its output stream to the
client and exiting.

## Unexpected Termination

If the server process exits unexpectedly, the client **SHOULD** restart it.
Because the protocol is stateless, any in-flight requests are simply lost and
the client can retry them against the fresh process. Active
[`subscriptions/listen`][subscriptions-listen] streams must also be
re-established after restart.

[sigterm]: https://pubs.opengroup.org/onlinepubs/9699919799/basedefs/signal.h.html

[terminateprocess]: https://learn.microsoft.com/windows/win32/api/processthreadsapi/nf-processthreadsapi-terminateprocess

[job-objects]: https://learn.microsoft.com/windows/win32/procthread/job-objects

## Backward Compatibility

A client that supports both modern (per-request-metadata) MCP versions and a
legacy version that requires an `initialize` handshake **SHOULD** probe with
[`server/discover`][server-discover] before sending any other request,
setting its preferred modern version in `_meta`. The probe has three
possible outcomes:

* The server returns a `DiscoverResult`: the server is modern. Select a
  mutually supported version from `supportedVersions` and continue.
* The server returns a recognized modern JSON-RPC error such as
  [`UnsupportedProtocolVersionError`][unsupported-version]: the server is
  modern but does not support the requested version. Use one of the versions
  in its advertised `supported` list. Do **not** fall back to `initialize`.
* The server returns any other error, or does not respond within a
  reasonable timeout: the server is legacy. Fall back to the `initialize`
  handshake.

The fallback **MUST NOT** be keyed to one specific error code: legacy servers
respond to unknown pre-`initialize` requests with implementation-defined
errors (commonly `-32601` or `-32602`) or not at all.

A client that only supports modern versions does not need to probe, but
probing is still **RECOMMENDED**: some legacy servers do not validate that a
request arrives after `initialize` and would process an era-ambiguous method
(such as `tools/call`) under legacy semantics. Probing yields a
deterministic failure instead.

See [Versioning: Backward Compatibility][lifecycle-compat] for the era model
and a compatibility matrix for implementors.

[server-discover]: /specification/2026-07-28/schema#discoverrequest

[unsupported-version]: /specification/2026-07-28/schema#unsupportedprotocolversionerror

[lifecycle-compat]: /specification/2026-07-28/basic/versioning#backward-compatibility-with-initialization-based-versions