# Streamable HTTP
Source: https://modelcontextprotocol.io/specification/2026-07-28/basic/transports/streamable-http

> [!NOTE]
>
> Streamable HTTP was introduced in protocol version 2025-03-26 as a replacement
> for the \[HTTP+SSE transport]\[http-sse] from protocol version 2024-11-05.

> [!NOTE]
>
> Revision 2026-07-28 changed the behavior of Streamable HTTP. Clients must
> ensure they handle backwards compatibility correctly. Changes included:
>
> * Removal of the GET stream endpoint.
> * Removal of protocol-level sessions.
>
> See the [changelog](/specification/2026-07-28/changelog) and
> [Backward Compatibility](#backward-compatibility) below.

In the **Streamable HTTP** transport, the server operates as an independent
process that can handle multiple client connections. At a glance:

* The server exposes a single HTTP endpoint (the **MCP endpoint**) that
  accepts POST.
* The client sends every JSON-RPC request or notification as its own HTTP
  POST.
* The server answers each request with either a single JSON object or a
  [Server-Sent Events][sse] (SSE) stream scoped to that request, carrying
  request-related notifications followed by the final response.
* Server-to-client interactions (sampling, elicitation, roots) are embedded
  in results as input requests per
  [Multi Round-Trip Requests (MRTR)][mrtr] ([SEP-2322][sep-2322]).
* Long-lived change notifications (such as list changes and resource updates)
  are delivered on the response stream of a
  [`subscriptions/listen`][subscriptions-listen] request.

See [Message Flow](#message-flow) for sequence diagrams of these
interactions.

The server **MUST** provide a single HTTP endpoint path (hereafter referred to
as the **MCP endpoint**) that supports POST. For example, this could be a URL
like `https://example.com/mcp`.

[http-sse]: /specification/2024-11-05/basic/transports#http-with-sse

[sse]: https://en.wikipedia.org/wiki/Server-sent_events

## Security & Endpoint

When implementing Streamable HTTP transport:

1. Servers **MUST** validate the `Origin` header on all incoming connections
   to prevent DNS rebinding attacks.
   * If the `Origin` header is present and invalid, servers **MUST** respond
     with HTTP 403 Forbidden. The HTTP response body **MAY** comprise a
     JSON-RPC *error response* that has no `id`.
2. When running locally, servers **SHOULD** bind only to localhost
   (127.0.0.1) rather than all network interfaces (0.0.0.0).
3. Servers **SHOULD** implement proper authentication for all connections.

Without these protections, attackers could use DNS rebinding to interact with
local MCP servers from remote websites.

## Sending Messages

Every JSON-RPC message sent from the client **MUST** be a new HTTP POST
request to the MCP endpoint.

1. The client **MUST** use HTTP POST to send JSON-RPC messages.
2. The client **MUST** include an `Accept` header listing both
   `application/json` and `text/event-stream` as supported content types.
3. The client **MUST** include the [request metadata headers](#request-metadata)
   on each POST request.
4. The body of the HTTP POST **MUST** be a single JSON-RPC *request* or
   *notification*. The client **MUST NOT** send JSON-RPC *responses*.
5. If the body is a JSON-RPC *notification*:
   * If the server accepts it, the server **MUST** return HTTP status code
     `202 Accepted` with no body.
   * If the server cannot accept it, it **MUST** return an HTTP error status
     code (e.g., `400 Bad Request`). The HTTP response body **MAY** comprise
     a JSON-RPC *error response* that has no `id`.
6. If the body is a JSON-RPC *request*, the server **MUST** return either
   `Content-Type: application/json` (a single JSON object) or
   `Content-Type: text/event-stream` (an SSE response stream). The client
   **MUST** support both.

> [!NOTE]
>
> This revision of the core protocol defines no client-to-server
> *notifications* over Streamable HTTP. The only client-sent notification in
> the core protocol, `notifications/cancelled`, is used only on the
> [stdio](/specification/2026-07-28/basic/transports/stdio) transport; on
> Streamable HTTP, closing the SSE response stream is itself the cancellation
> signal and no `notifications/cancelled` message is expected (see
> \[Cancellation]\[cancellation]). The notification rules above describe the
> transport mechanics for a notification POST; header requirements for
> notification POSTs are not defined by this revision.

## Receiving Messages

When the server returns an SSE response stream
(`Content-Type: text/event-stream`):

* The server **MAY** send JSON-RPC *notifications* — for example,
  [`notifications/progress`][notifications-progress]
  or [`notifications/message`][notifications-message] —
  before the final response. These notifications **MUST** relate to the
  originating client request.
* The server **MUST NOT** send independent JSON-RPC *requests* on this stream.
  Server-to-client interactions (sampling, elicitation, list-roots) are
  embedded as input requests inside an
  [`InputRequiredResult`][input-required-result] per
  [MRTR][mrtr] ([SEP-2322][sep-2322]), not delivered as separate requests on
  this or any other stream. This is a change from Streamable HTTP in protocol
  versions `2025-03-26` through `2025-11-25`, where servers could send such
  requests on SSE streams.
* The final JSON-RPC *response* **SHOULD** terminate the stream.

Long-lived notification streams are obtained by sending a
[`subscriptions/listen`][subscriptions-listen]
request. The server's response is itself an SSE stream that stays open and
delivers the change notifications the client opted in to (such as
`notifications/tools/list_changed` or `notifications/resources/updated`).
Request-scoped notifications like `notifications/progress` and
`notifications/message` are **not** delivered on the listen stream — they
flow only on the response stream of the request they relate to.

When initiating an SSE stream, servers **SHOULD** include the
`X-Accel-Buffering: no` header in the HTTP response. This instructs reverse
proxies (such as nginx) to disable response buffering, ensuring that SSE
events are delivered to clients immediately rather than being held in a
buffer. Without this header, proxies may accumulate messages before sending
them to the client, introducing unwanted latency and potentially breaking the
real-time nature of SSE communication.

> [!NOTE]
>
> For long-lived streams — in particular the
> \[`subscriptions/listen`]\[subscriptions-listen] response stream — servers are
> encouraged to periodically emit an SSE comment line (a line beginning with a
> colon, e.g. `:\r\n`) as a keep-alive. This keeps the connection from being
> closed by intermediaries or client idle timeouts during quiet periods when no
> notifications are flowing. Per the \[SSE specification]\[sse], any line beginning
> with a colon is a comment that carries no event data; clients must ignore such
> lines and must not treat them as malformed input.

Resumable SSE streams via `Last-Event-ID` are not supported.

[notifications-progress]: /specification/2026-07-28/basic/patterns/progress

[notifications-message]: /specification/2026-07-28/server/utilities/logging

[input-required-result]: /specification/2026-07-28/schema#inputrequiredresult

[mrtr]: /specification/2026-07-28/basic/patterns/mrtr

[sep-2322]: /seps/2322-MRTR

[subscriptions-listen]: /specification/2026-07-28/basic/patterns/subscriptions

## Message Flow

The following diagrams illustrate the message flows on a single MCP endpoint.

**Requests and responses.** Each request is its own POST; the server chooses
per request whether to respond with a single JSON object or an SSE stream:

```mermaid theme={null}
sequenceDiagram
    participant Client
    participant Server

    note over Client,Server: Simple response
    Client->>Server: POST tools/call (JSON-RPC request)
    Server-->>Client: 200 OK, application/json<br/>JSON-RPC response

    note over Client,Server: Streaming response
    Client->>Server: POST tools/call (JSON-RPC request)
    note over Server: Opens SSE stream<br/>scoped to this request
    Server-->>Client: SSE: notifications/progress
    Server-->>Client: SSE: notifications/progress
    Server-->>Client: SSE: JSON-RPC response
    note over Client,Server: Stream closes

    note over Client,Server: Notification
    Client->>Server: POST (JSON-RPC notification)
    Server-->>Client: 202 Accepted
```

**Server-to-client interactions (MRTR).** When the server needs input from
the client — sampling, elicitation, or roots — it does not send its own
JSON-RPC request. It returns an
[`InputRequiredResult`][input-required-result] containing `inputRequests`,
and the client retries the original request with the matching
`inputResponses` (see [Multi Round-Trip Requests][mrtr]):

```mermaid theme={null}
sequenceDiagram
    participant Client
    participant Server

    Client->>Server: POST tools/call (id: 1)
    note over Server: Needs user input or<br/>an LLM completion
    Server-->>Client: InputRequiredResult<br/>(inputRequests: elicitation/create)
    note over Client: Gathers the requested input
    Client->>Server: POST tools/call (id: 2)<br/>(original params + inputResponses)
    Server-->>Client: Final result
```

**Change notifications.** Clients that want server-initiated change
notifications open a long-lived stream with
[`subscriptions/listen`][subscriptions-listen]; the response stream stays
open and carries only the notification types the client opted in to:

```mermaid theme={null}
sequenceDiagram
    participant Client
    participant Server

    Client->>Server: POST subscriptions/listen<br/>(notification filter)
    Server-->>Client: SSE: notifications/subscriptions/acknowledged
    note over Client,Server: Stream stays open
    Server-->>Client: SSE: notifications/tools/list_changed
    Server-->>Client: SSE: notifications/resources/updated
    note over Client,Server: Until the client or server closes the stream
```

## Cancellation

Closing the SSE response stream **MUST** be treated by the server as
cancellation of that request. Because each request has its own response
stream, the transport-level disconnect is unambiguous. The server **SHOULD**
stop work on the cancelled request as soon as practical and **MUST NOT** send
any further messages for it. See
[Cancellation][cancellation] for the full rules.

[cancellation]: /specification/2026-07-28/basic/patterns/cancellation

## Request Metadata

The Streamable HTTP transport mirrors selected JSON-RPC body fields into HTTP
headers so that intermediaries (load balancers, gateways, observability
tooling) can route and inspect requests without parsing the body.

### Protocol Version Header

Every POST request to the MCP endpoint **MUST** include an
`MCP-Protocol-Version` header.

For example: `MCP-Protocol-Version: 2026-07-28`

The header value **MUST** match the
`io.modelcontextprotocol/protocolVersion` field carried in the request body's
`_meta`. If the values do not match, the server **MUST** reject the request
with `400 Bad Request` and a `HeaderMismatch` JSON-RPC error
(see [Server Validation](#server-validation)).

If the server does not implement the requested protocol version (whether the
version is unknown to the server, or is a known version the server has chosen
not to support), it **MUST** respond with `400 Bad Request` and an
[`UnsupportedProtocolVersionError`][unsupported-version]
listing its supported versions. See
[Versioning: Protocol Version Negotiation][lifecycle-version]
for the negotiation flow.

If the server does not implement the requested RPC method, it **MUST** respond
with `404 Not Found` and a JSON-RPC error with code `-32601`
(`Method not found`). The JSON-RPC error body distinguishes this case from a
`404` returned by a legacy [HTTP+SSE][http-sse] server that does not host the
modern MCP endpoint (see [Backward Compatibility](#backward-compatibility)).

A server that supports clients implementing protocol versions earlier than
`2025-06-18` (which did not define the `MCP-Protocol-Version` header) **MAY**
treat a request that omits the header as protocol version `2025-03-26`. A
server that does not support such clients **MUST** reject a request without
the header per [Server Validation](#server-validation).

[unsupported-version]: /specification/2026-07-28/schema#unsupportedprotocolversionerror

[lifecycle-version]: /specification/2026-07-28/basic/versioning#protocol-version-negotiation

### Standard Request Headers

| Header Name | Source Field | Required For |
| - | - | - |
| `Mcp-Method` | `method` | All requests |
| `Mcp-Name` | `params.name` or `params.uri` | `tools/call`, `resources/read`, `prompts/get` requests |

These headers are **REQUIRED** for compliance.

If the `Mcp-Name` source value cannot be safely represented as a plain ASCII
header value, clients **MUST** encode it using the Base64 sentinel format
described in [Value Encoding](#value-encoding).

**`tools/call` request:**

```http theme={null}
POST /mcp HTTP/1.1
Host: example.com
Content-Type: application/json
Accept: application/json, text/event-stream
MCP-Protocol-Version: 2026-07-28
Mcp-Method: tools/call
Mcp-Name: get_weather

{
  "jsonrpc": "2.0",
  "id": 1,
  "method": "tools/call",
  "params": {
    "name": "get_weather",
    "arguments": {
      "location": "Seattle, WA"
    },
    "_meta": {
      "io.modelcontextprotocol/protocolVersion": "2026-07-28",
      "io.modelcontextprotocol/clientInfo": {
        "name": "ExampleClient",
        "version": "1.0.0"
      },
      "io.modelcontextprotocol/clientCapabilities": {}
    }
  }
}
```

**`resources/read` request:**

```http theme={null}
POST /mcp HTTP/1.1
Host: example.com
Content-Type: application/json
Accept: application/json, text/event-stream
MCP-Protocol-Version: 2026-07-28
Mcp-Method: resources/read
Mcp-Name: file:///projects/myapp/config.json

{
  "jsonrpc": "2.0",
  "id": 2,
  "method": "resources/read",
  "params": {
    "uri": "file:///projects/myapp/config.json",
    "_meta": {
      "io.modelcontextprotocol/protocolVersion": "2026-07-28",
      "io.modelcontextprotocol/clientInfo": {
        "name": "ExampleClient",
        "version": "1.0.0"
      },
      "io.modelcontextprotocol/clientCapabilities": {}
    }
  }
}
```

### Custom Headers from Tool Parameters

MCP servers **MAY** designate specific tool parameters to be mirrored into
HTTP headers using an `x-mcp-header` extension property in the parameter's
schema within the tool's `inputSchema`. See
[Tool Definitions][tool-definitions] for
details on how to annotate tool parameters.

While the use of `x-mcp-header` is optional for servers, clients **MUST**
support this feature. When a server's tool definition includes
`x-mcp-header` annotations, conforming clients **MUST** mirror the
designated parameter values into HTTP headers.

[tool-definitions]: /specification/2026-07-28/server/tools#x-mcp-header

#### Schema Extension

The `x-mcp-header` property specifies the name portion used to construct
the header name `Mcp-Param-{name}`.

**Constraints on `x-mcp-header` values**:

* **MUST NOT** be empty
* **MUST** match HTTP field-name token syntax (`1*tchar`, [RFC 9110 Section 5.1](https://datatracker.ietf.org/doc/html/rfc9110#section-5.1))
* **MUST NOT** contain control characters, including carriage return (CR, `\r`)
  or line feed (LF, `\n`)
* **MUST** be case-insensitively unique among all `x-mcp-header` values in
  the `inputSchema`
* **MUST** only be applied to parameters with primitive types (integer,
  string, boolean). Parameters with type `number` are not permitted.
  Integer values **MUST** be within the safe range for JavaScript
  (−2<sup>53</sup>+1 to 2<sup>53</sup>−1)
* **MUST** only be applied to properties that are *statically reachable*
  from the schema root: reachable via a chain consisting solely of
  `properties` keys. The chain **MUST NOT** pass through `items` (or any
  other array keyword), composition keywords (`oneOf`, `anyOf`, `allOf`,
  `not`), conditional keywords (`if`/`then`/`else`), or `$ref`. Nested
  object properties are permitted as long as every step in the chain is a
  `properties` key. An `x-mcp-header` annotation anywhere else makes the
  annotation — and thus the tool definition — invalid.

Header extraction is defined as reading the instance value at the exact
property path of the annotated property (the chain of `properties` keys
leading to it). If no value is present at that path in the call arguments,
the header is omitted.

Clients using the Streamable HTTP transport **MUST** reject tool definitions
where any `x-mcp-header` value violates these constraints. Rejection means
the client **MUST** exclude the invalid tool from the result of `tools/list`.
Clients **SHOULD** log a warning when rejecting a tool definition, including
the tool name and the reason for rejection. This ensures that a single
malformed tool definition does not prevent other valid tools from being used.
Clients using other transports (e.g., stdio) **MAY** ignore `x-mcp-header`
annotations entirely.

**Example tool definition:**

```json theme={null}
{
  "name": "execute_sql",
  "description": "Execute SQL on Google Cloud Spanner",
  "inputSchema": {
    "type": "object",
    "properties": {
      "region": {
        "type": "string",
        "description": "The region to execute the query in",
        "x-mcp-header": "Region"
      },
      "query": {
        "type": "string",
        "description": "The SQL query to execute"
      }
    },
    "required": ["region", "query"]
  }
}
```

**Resulting HTTP request:**

```http theme={null}
POST /mcp HTTP/1.1
Host: example.com
Content-Type: application/json
Accept: application/json, text/event-stream
MCP-Protocol-Version: 2026-07-28
Mcp-Method: tools/call
Mcp-Name: execute_sql
Mcp-Param-Region: us-west1

{
  "jsonrpc": "2.0",
  "id": 1,
  "method": "tools/call",
  "params": {
    "_meta": {
      "io.modelcontextprotocol/protocolVersion": "2026-07-28",
      "io.modelcontextprotocol/clientInfo": {
        "name": "ExampleClient",
        "version": "1.0.0"
      },
      "io.modelcontextprotocol/clientCapabilities": {}
    },
    "name": "execute_sql",
    "arguments": {
      "region": "us-west1",
      "query": "SELECT * FROM users"
    }
  }
}
```

#### Value Encoding

Clients **MUST** encode parameter values before including them in HTTP
headers to ensure safe transmission and prevent injection attacks.

**Type conversion**: Convert the parameter value to its string representation:

* `string`: Use the value as-is
* `integer`: Convert to decimal string representation (e.g., `42`, `-7`)
* `boolean`: Convert to lowercase `"true"` or `"false"`

Per [RFC 9110][rfc9110-values],
HTTP header field values must consist of visible ASCII characters
(0x21-0x7E), space (0x20), and horizontal tab (0x09). When a value cannot
be safely represented as a plain ASCII header value (e.g., it contains
non-ASCII characters, control characters, or has leading/trailing
whitespace), clients **MUST** use Base64 encoding of the UTF-8
representation with the following format:

```text theme={null}
Mcp-Param-{Name}: =?base64?{Base64EncodedValue}?=
```

The same encoding rule applies to the `Mcp-Name` header value. Tool and
prompt names are only **SHOULD**-constrained to header-safe characters, so a
name (or resource URI) outside the safe set is carried as:

```text theme={null}
Mcp-Name: =?base64?{Base64EncodedValue}?=
```

The prefix `=?base64?` and suffix `?=` indicate that the value is
Base64-encoded. These markers are case-sensitive and **MUST** appear exactly
as shown (lowercase). Servers and intermediaries that need to inspect these
values **MUST** decode them accordingly. In particular, servers **MUST**
decode an encoded `Mcp-Name` or `Mcp-Param-{Name}` value before comparing it
to the corresponding request body value during
[Server Validation](#server-validation).

To avoid ambiguity, clients **MUST** also Base64-encode any plain-ASCII
value that matches the sentinel pattern (i.e., starts with `=?base64?`
and ends with `?=`).

**Encoding examples:**

| Original Value | Reason | Encoded Header Value |
| - | - | - |
| `"us-west1"` | Plain ASCII | `Mcp-Param-Region: us-west1` |
| `"Hello, 世界"` | Contains non-ASCII | `Mcp-Param-Greeting: =?base64?SGVsbG8sIOS4lueVjA==?=` |
| `" padded "` | Leading/trailing spaces | `Mcp-Param-Text: =?base64?IHBhZGRlZCA=?=` |
| `"line1\nline2"` | Contains newline | `Mcp-Param-Text: =?base64?bGluZTEKbGluZTI=?=` |
| `"=?base64?literal?="` | Matches sentinel pattern | `Mcp-Param-Val: =?base64?PT9iYXNlNjQ/bGl0ZXJhbD89?=` |

[rfc9110-values]: https://datatracker.ietf.org/doc/html/rfc9110#name-field-values

#### Client Behavior

When constructing a `tools/call` request via HTTP transport, the client
**MUST**:

1. Extract the values for any standard headers from the request body (e.g.,
   `method`, `params.name`, `params.uri`).
2. Append the `Mcp-Method` header and, if applicable, `Mcp-Name` header to
   the request.
3. Inspect the tool's `inputSchema` for properties marked with
   `x-mcp-header` and extract the value at each annotated property's exact
   property path, omitting the header when no value is present (see
   [Schema Extension](#schema-extension)).
4. Encode the values according to the [Value Encoding](#value-encoding)
   rules.
5. Append a `Mcp-Param-{Name}: {Value}` header to the request.

If the server rejects a request with a
[`HeaderMismatch`](#server-validation) error because required
`Mcp-Param-*` headers are missing or do not match the body, the client
**SHOULD** call `tools/list` to check for changes to the tool's
`inputSchema`, then retry the original request with the appropriate
headers.

#### Server Behavior for Custom Headers

Intermediate servers that do not recognize an `Mcp-Param-{Name}` header
**MUST** forward it and otherwise ignore it, as required by the
[HTTP Semantics RFC][http-semantics].

Servers **MUST** reject requests with a recognized `Mcp-Param-{Name}` header
that contains invalid characters (see [Value Encoding](#value-encoding)).

Any server that processes the message body **MUST** validate that encoded
header values, after decoding if Base64-encoded, match the corresponding
values in the request body. Servers **MUST** reject requests with a
`400 Bad Request` HTTP status and JSON-RPC error code `-32020`
(`HeaderMismatch`) if any validation fails.

| Scenario | Client Behavior | Server Behavior |
| - | - | - |
| Parameter value provided | Client MUST include the header | Server MUST validate header matches body |
| Parameter value is `null` | Client MUST omit the header | Server MUST NOT expect the header |
| Parameter not in arguments | Client MUST omit the header | Server MUST NOT expect the header |
| Client omits header but value is in body | Non-conforming client | Server MUST reject the request |

[http-semantics]: https://www.rfc-editor.org/rfc/rfc9110.html#name-field-names

### Case Sensitivity

Header names (called "field names" in
[RFC 9110][rfc9110-names])
are case-insensitive. Clients and servers **MUST** use case-insensitive
comparisons for header names. Header *values* (such as method names) are
case-sensitive.

[rfc9110-names]: https://datatracker.ietf.org/doc/html/rfc9110#name-field-names

### Server Validation

Servers that process the request body **MUST** reject requests where the
values specified in the headers do not match the corresponding values in the
request body. This prevents potential security vulnerabilities when
different components in the network rely on different sources of truth
(e.g., a load balancer routing on the header value while the MCP server
executes based on the body value).

> [!NOTE]
>
> When validating integer parameter values, servers **SHOULD** compare the
> header value and the body value numerically rather than as strings (e.g.,
> `42.0` and `42` are considered equal).

When rejecting a request due to header validation failure, servers **MUST**
return HTTP status `400 Bad Request` and **MUST** include a JSON-RPC error
response using the following error code:

| Code | Name | Description |
| - | - | - |
| `-32020` | [`HeaderMismatch`](/specification/2026-07-28/schema#headermismatcherror) | The HTTP headers do not match the corresponding values in the request body, or required headers are missing/malformed. |

This error code is allocated from the sub-range the MCP specification
reserves for protocol-defined errors. See
[Error Codes](/specification/2026-07-28/basic/index#error-codes).

**Example error response:**

```json theme={null}
{
  "jsonrpc": "2.0",
  "id": 1,
  "error": {
    "code": -32020,
    "message": "Header mismatch: Mcp-Name header value 'foo' does not match body value 'bar'"
  }
}
```

Validation failure conditions include:

* A required standard header (`MCP-Protocol-Version`, `Mcp-Method`,
  `Mcp-Name`) is missing.
* A header value does not match the corresponding request body value.
  For headers that permit the Base64 sentinel encoding (`Mcp-Name` and
  `Mcp-Param-{Name}`), servers **MUST** decode encoded values (see
  [Value Encoding](#value-encoding)) before comparing them to the body value.
* A header value contains invalid characters.

> [!NOTE]
>
> Intermediaries **MUST** return an appropriate HTTP error status (e.g.,
> `400 Bad Request`) for validation failures but are not required to return
> a JSON-RPC error response.

> [!NOTE]
>
> Intermediaries that enforce policy based on mirrored headers (e.g., routing
> or rate-limiting by tenant) **SHOULD** verify that the `MCP-Protocol-Version`
> header indicates a version that requires header–body validation. If the
> version is older or the header is absent, the intermediary **SHOULD** reject
> the request rather than trusting unvalidated header values.

> [!NOTE]
>
> An \[MRTR]\[mrtr] retry has the same `Mcp-Method` and `Mcp-Name` as the original
> request. Only `inputResponses` or `requestState` in the body identifies it as a retry.

## Backward Compatibility

A client that supports both modern (per-request-metadata) MCP versions and a
legacy version that requires an `initialize` handshake **MAY** detect which
era the server implements by attempting a modern request first. On
`400 Bad Request`, the client **SHOULD** inspect the response body before
falling back: modern servers also use `400` for
[`UnsupportedProtocolVersionError`][unsupported-version],
`MissingRequiredClientCapabilityError`, and header-validation failures.

* If the body contains a recognized modern JSON-RPC error, the server speaks
  a modern version of MCP — retry using the advertised `supported` versions
  or correct the request, rather than falling back.
* If the body is empty or is not a recognized modern JSON-RPC error, fall
  back to `initialize` and continue with the legacy version for subsequent
  requests.

See [Versioning: Backward Compatibility][lifecycle-compat] for the era model
and a compatibility matrix for implementors.

### Earlier Streamable HTTP Revisions

Protocol versions `2025-03-26` through [`2025-11-25`](/specification/2025-11-25/basic/transports)
also used the Streamable HTTP transport, but in a different shape: servers could assign a session via
the `Mcp-Session-Id` header (terminated with HTTP DELETE), clients could open
a standalone SSE stream with HTTP GET to receive server-initiated messages,
servers could send JSON-RPC *requests* on SSE streams, and streams were
resumable via `Last-Event-ID`. None of these mechanisms are part of this
revision.

A server that supports only this revision and receives such traffic from an
older client **SHOULD** respond as follows:

* HTTP GET or DELETE to the MCP endpoint: respond with
  `405 Method Not Allowed`.
* An `Mcp-Session-Id` header on a request: ignore it, and do not mint or echo
  session IDs.
* A `Last-Event-ID` header: ignore it; streams are not resumable.

Servers and clients that need to interoperate with counterparts speaking
those protocol versions implement the behavior described in the corresponding
revision (for example,
[2025-11-25: Streamable HTTP](/specification/2025-11-25/basic/transports#streamable-http)),
in addition to the version-negotiation fallback described above.

### HTTP+SSE Transport (2024-11-05)

> [!WARNING]
>
> **Deprecated**: The \[HTTP+SSE transport]\[http-sse] from protocol version
> 2024-11-05 has been deprecated since protocol version `2025-03-26` and is
> classified as Deprecated under the [feature lifecycle
> policy](/community/feature-lifecycle#deprecating-a-feature)
> ([SEP-2596](https://github.com/modelcontextprotocol/modelcontextprotocol/pull/2596)).
> New implementations **SHOULD NOT** adopt it; existing implementations
> **SHOULD** migrate to [Streamable
> HTTP](/specification/2026-07-28/basic/transports/streamable-http). It is
> eligible for removal in a future revision; see the [deprecated features
> registry](/specification/2026-07-28/deprecated).

Clients and servers can maintain backward compatibility with the
deprecated [HTTP+SSE transport][http-sse] (from
protocol version 2024-11-05) as follows:

**Servers** wanting to support older clients should:

* Continue to host both the SSE and POST endpoints of the old transport,
  alongside the new "MCP endpoint" defined for the Streamable HTTP transport.
  * It is also possible to combine the old POST endpoint and the new MCP
    endpoint, but this may introduce unneeded complexity.

**Clients** wanting to support older servers should:

1. Accept an MCP server URL from the user, which may point to either a server
   using the old transport or the new transport.
2. Attempt to POST a request to the server URL, with an `Accept` header as
   defined above:
   * If it succeeds, the client can assume this is a server supporting the
     new Streamable HTTP transport.
   * If it fails with HTTP status code `400 Bad Request`, `404 Not Found`,
     or `405 Method Not Allowed` **and** the response body is not a
     recognized modern JSON-RPC error (a modern server returns one for
     unsupported version, unknown method, or header-validation failure):
     * Issue a GET request to the server URL, expecting that this will open
       an SSE stream and return an `endpoint` event as the first event.
     * When the `endpoint` event arrives, the client can assume this is a
       server running the old HTTP+SSE transport, and should use that
       transport for all subsequent communication.

[lifecycle-compat]: /specification/2026-07-28/basic/versioning#backward-compatibility-with-initialization-based-versions